Claude Code for Enterprise
Steer what you ship
Hand your team the coding agent enterprises count on with access to real systems.

*Salesforce Ventures is an investor in Anthropic.
1 of 6: Muralidhar Krishnaprasad, and Richard Pack, Salesforce
“We intentionally let the model open PRs, review code, and query our logging systems and analytical databases, all to help people move faster. That’s where Anthropic’s built-in safeguards are really critical.”
~36%
of pull requests start as a prompt, with the work done in an isolated dev box
“Citi chose to leverage Claude as part of its AI powered Developer Platform because of its advanced planning and agentic coding capabilities, focus on safety and reliability, and compatibility with our workloads.”
79%
reduced time to market for new features (from 24 days to 5 days)
“Enterprise AI requires pairing frontier intelligence with inline runtime security and agent governance. Our collaboration with Anthropic helps to turn the promise of secure autonomous AI into an enterprise reality.”
“Our engineers are now able to execute fleet-wide migrations at a pace that simply wasn't possible before. It's a promising sign of how AI can reduce the complexity of maintaining large code bases and a clear signal of how AI is reshaping development velocity.”
89%
employee adoption, 800+ AI agents deployed, 10x app usage growth
“Claude Code is moving our team up a level: we decide what needs to happen, and smooth the process so it can build and verify end-to-end. A big part of my job now is to keep as many instances of Claude Code busy as possible.”
1.5x
increase in merged PRs among top 100 contributors, with 90%+ of engineers using Claude Code daily
Designed for your most ambitious work, with safety, privacy, and security built in.
Agentic, within limits you set
Claude Code helps you build features in natural language. It writes code, creates tests, and opens PRs so your team spends time on decisions instead of implementation. Your admins set its baseline permissions, and managed rules take precedence over the ones developers add.
Full context, clear boundaries
Claude reads your entire codebase, helping to make legacy migrations (opens in new tab) and cross-file debugging easier to manage. With the sandbox on, the operating system limits which files and sites Claude's commands can reach.
Reviews before risky actions
In auto mode, a separate model checks higher-risk actions before they run. In an Anthropic study of 1,053 paid testers in a test environment, people caught 13.6% of injected dangerous commands, and auto mode blocked 89% of the same commands. Auto mode reduces risk but doesn't eliminate it.
Frontier models with safeguards built in
Current Claude models are trained to decline destructive actions, tested before release, and documented in published system cards. On the Anthropic API, new models can reach your team automatically.
Deploy and manage Claude Code across your organization.
Contribution metrics
BetaSee usage patterns and productivity gains from your team in a single dashboard, including PRs and committed code written with Claude Code's help.
Server managed settings
Set tool permissions, file access, and MCP servers for your whole org from one admin panel, no MDM required. Managed rules take precedence over those developers add.
Monitoring and auditing
Export session, token, and cost metrics with OpenTelemetry. On Enterprise, the Compliance API lets you pull activity and audit logs into your SIEM.
Access and permissions
Control access with SSO. Enterprise adds role-based permissions, SCIM provisioning, tenant restrictions for personal accounts, and IP allowlisting.
Spend and model control
On Enterprise, set spend limits for your org, groups, or individuals, choose which models people can use, and cap effort levels by role.
Security Center
BetaCompare your security settings to our recommended configuration, where there is one, in Organization settings (Enterprise plans only).
Enterprise governance is built in with SOC 2 Type II, ISO 27001, and ISO 42001 certified. Claude Code for Enterprise is encrypted in transit and at rest.
Controls you set
Permissions, sandboxing (macOS, Linux and WSL2), and deny rules can be enforced through managed settings.
Models trained for safety
Current Claude models are trained to decline destructive actions and are tested before release.
Open communication
We post service incidents on our status page (opens in new tab), and share the methods behind our safeguards for transparency.
Hand off work from Slack
Tag @Claude in a thread with a bug report or a feature request. Claude reads the whole thread, works through the task in stages, and posts the pull request back in the thread. Everything stays in the channel history, where your team can see it.
Set recurring work to run on its own
BetaSave a prompt, your repositories, and your plugins once. Claude Code runs them in the cloud on a schedule, from an API call, or when a GitHub event fires. Each run is a full session you can open, follow, and steer.
Code Review on your pull requests
Code Review can check pull requests automatically, in the repositories you choose. The optional security guidance plugin reviews the code Claude writes as it goes, and Claude Security (beta) finds and suggests fixes for issues in the code you already have.
Team
Claude Code is included with Team plan. Includes self-serve seat management and additional usage at standard API rates.
From $20
Per seat / month, billed annually
- Claude Code with Code Review, scheduled tasks (beta), and contribution metrics (beta)
- Claude Cowork, Artifacts, and more
- Claude Tag, Microsoft 365, and enterprise search
- SSO, central billing, and admin controls
- Mixed seat types and up to $500 a month in pooled API credits
Enterprise
Enterprise includes everything in the Team plan, plus advanced security, data, and user management.
All Team plan features, plus:
- Claude Security for managed vulnerability scanning (beta)
- Group spend limits and role-based permissions
- SCIM, audit logs, and the Compliance API
- Custom data retention controls
- Network-level access control and IP allowlisting
Usage limits (opens in new tab) apply. Prices shown don’t include applicable tax. Price and plans are subject to change at Anthropic's discretion.
Your admins set permissions, sandboxing, and deny rules through managed settings, and managed rules take precedence over the ones developers add. Claude is trained to resist hidden instructions and decline destructive actions. We post service incidents on our status page and share the methods behind our safeguards. Local sessions run on your machine and call the model API directly. Cloud sessions run in isolated virtual machines.
Claude Code deploys through Amazon Bedrock, Gemini Enterprise Agent Platform, or Microsoft Foundry, integrating with your existing IAM configurations, plus CloudTrail logging on AWS. You can export usage and activity to your observability stack with OpenTelemetry, and on Claude Enterprise the Compliance API lets security teams pull Claude Code session records from the CLI and desktop app for audits and eDiscovery.
Yes. Deploy CLAUDE.md files to system directories for company-wide standards, or create repository-specific files for project architecture and contribution guidelines. Claude Code references these automatically.
Everything in Team, plus advanced security, data, and user management, including: SCIM, role-based permissions, custom data retention, and IP allowlisting.
Support options vary by agreement. Contact sales for details.
Deploy through Anthropic Cloud (SaaS), Amazon Bedrock, Gemini Enterprise Agent Platform, and Microsoft Foundry. VPC isolation and private endpoints may be available through your cloud provider.

